---
name: matter-workspace
description: >
  Manage matter workspaces — new, list, switch, close, or detach (practice-level).
  Use when a multi-client practitioner needs to create a matter, switch the active
  matter, list matters, archive a matter, or detach to practice-level context, or
  when another skill needs to know which matter it's working in.
argument-hint: "<new | list | switch | close | none> [slug]"
---

# /matter-workspace

Practitioners work across multiple clients and matters. A matter workspace keeps one client or engagement's context separate from every other. This command manages those workspaces.

## Subcommands

- `/commercial-legal:matter-workspace new <slug>` — create a new matter workspace, run a short intake, write `matter.md`
- `/commercial-legal:matter-workspace list` — list matters with status and active flag
- `/commercial-legal:matter-workspace switch <slug>` — set the active matter
- `/commercial-legal:matter-workspace close <slug>` — archive a matter (move to `~/.claude/plugins/config/claude-for-legal/commercial-legal/matters/_archived/`, never delete)
- `/commercial-legal:matter-workspace none` — detach from any active matter, work at practice-level only

## Instructions

1. Read `~/.claude/plugins/config/claude-for-legal/commercial-legal/CLAUDE.md` — confirm the `## Matter workspaces` section is populated. If `Enabled` is `✗`, tell the user: "Matter workspaces are off — you're configured as an in-house practice with one client, so the plugin works from practice-level context automatically. If you actually work across multiple clients, re-run `/commercial-legal:cold-start-interview --redo` and select a private-practice setting. Otherwise, you don't need `/matter-workspace` at all." Don't error — the disabled state is the expected one for in-house users.
2. Use the subcommand logic below.
3. Dispatch on the first token of `$ARGUMENTS`:
   - `new` → run the intake interview, write `~/.claude/plugins/config/claude-for-legal/commercial-legal/matters/<slug>/matter.md`, seed `history.md` and `notes.md`.
   - `list` → enumerate `~/.claude/plugins/config/claude-for-legal/commercial-legal/matters/*/matter.md`, print a table, mark the active matter.
   - `switch` → update the `Active matter:` line in the practice-level CLAUDE.md.
   - `close` → move `~/.claude/plugins/config/claude-for-legal/commercial-legal/matters/<slug>/` to `~/.claude/plugins/config/claude-for-legal/commercial-legal/matters/_archived/<slug>/`, log the close date in `history.md`.
   - `none` → set `Active matter:` to `none — practice-level context only`.
4. Show the user what changed and confirm before writing.

## Notes

- The skill never reads across matters unless `Cross-matter context` is `on` in the practice-level CLAUDE.md.
- Archiving is not deletion — closed matters remain readable for retention/conflicts purposes.
- Slugs are lowercase with hyphens. If a slug is reused across archived and active, the archived one is preserved under `_archived/<slug>/`.

---

Multi-client practitioners (private practice — solo, small firm, large firm) work across many matters. Context from one must not leak into another. This skill is the thin file-management layer that makes that true.

**Default state is off.** In-house users never see this — they run at practice-level only. Matter workspaces turn on at cold-start for private-practice users, or by editing `## Matter workspaces` in the practice-level CLAUDE.md. If `Enabled` is `✗`, this skill does not run; the workflow above explains the disabled state and suggests `/commercial-legal:cold-start-interview --redo` for users who actually need matter isolation.

## Storage layout

All matter data lives under:

```
~/.claude/plugins/config/claude-for-legal/commercial-legal/
├── CLAUDE.md                       # practice-level practice profile
└── matters/
    ├── <slug>/
    │   ├── matter.md               # client, counterparty, matter type, key facts, overrides
    │   ├── history.md              # dated log of events, decisions, drafts, reviews
    │   ├── notes.md                # free-form working notes
    │   └── outputs/                # skill outputs for this matter (optional subfolder)
    └── _archived/
        └── <slug>/                 # closed matters — readable but not active
```

Slugs are lowercase with hyphens. Examples: `acme-msa-2026`, `zenith-renewal`, `vendor-xyz-nda`.

## Active matter is in the practice CLAUDE.md

The `Active matter:` line under `## Matter workspaces` in the practice-level CLAUDE.md is the single source of truth. Switching a matter edits that line. No separate state file.

## Subcommand logic

### `new <slug>`

1. Confirm slug is not already present in `matters/<slug>/` or `matters/_archived/<slug>/`. If reused, ask the user to pick a different slug.
2. Run the intake interview:
   - **Client** (the party we represent, or the internal business unit if in-house)
   - **Counterparty** (the other side — may be multiple)
   - **Matter type** (read the plugin's practice profile for typical categories; for commercial-legal: vendor MSA | customer agreement | NDA | SaaS subscription | amendment | renewal | other)
   - **Confidentiality level** (standard | heightened | clean-team — heightened prompts extra care in cross-matter settings)
   - **Key facts** (2–5 sentences: what this matter is about, who the stakeholders are, what's at stake)
   - **Matter-specific overrides to the practice playbook** (e.g., "client requires 24-month LoL cap not 12", "counterparty is a strategic partner — relationship-preserving tone")
   - **Related matters** (slugs of any connected matters)
3. Write `matters/<slug>/matter.md` using the template below.
4. Seed `matters/<slug>/history.md` with a single "Opened" entry.
5. Create an empty `matters/<slug>/notes.md`.
6. Do **not** auto-switch to the new matter. Ask: "Want to switch to `<slug>` now? (`/commercial-legal:matter-workspace switch <slug>`)"

### `list`

Enumerate `matters/*/matter.md`. Read each file's front-matter or first few lines to extract status. Print a table:

| Slug | Client | Matter type | Status | Opened | Active |
|---|---|---|---|---|---|

Mark the currently-active matter with `*`. Include `_archived/*` under a separate "Archived" heading if any exist.

### `switch <slug>`

1. Confirm `matters/<slug>/matter.md` exists. If not, offer `/commercial-legal:matter-workspace new <slug>`.
2. Edit the `Active matter:` line in the practice-level CLAUDE.md to `Active matter: <slug>`.
3. Show the user the matter.md summary so they can confirm they're on the right matter.

### `close <slug>`

1. Confirm `matters/<slug>/` exists.
2. Append a "Closed" entry to `matters/<slug>/history.md` with today's date.
3. Move `matters/<slug>/` → `matters/_archived/<slug>/`.
4. If the closed matter was the active matter, set `Active matter:` to `none — practice-level context only`.

### `none`

Set `Active matter:` in the practice-level CLAUDE.md to `none — practice-level context only`. Confirm with the user.

## `matter.md` template

```markdown
[WORK-PRODUCT HEADER — per plugin config ## Outputs — differs by role; see `## Who's using this` in the practice-level CLAUDE.md]

# Matter: [Client] — [short description]

**Slug:** [slug]
**Opened:** [YYYY-MM-DD]
**Status:** active
**Confidentiality:** [standard / heightened / clean-team]

---

## Parties

**Client:** [name]
**Counterparty:** [name(s)]

## Matter type

[vendor MSA | customer agreement | NDA | SaaS subscription | amendment | renewal | other — with one-line rationale]

## Key facts

[2–5 sentences. What this matter is about. Who the stakeholders are. What's at stake. What makes it different from the default playbook.]

## Matter-specific overrides

*Any deviation from the practice-level playbook that applies to this matter and only this matter.*

- [e.g., "LoL cap: client requires 24 months, not house standard 12."]
- [e.g., "Tone: relationship-preserving — counterparty is a strategic partner."]
- [e.g., "Governing law: must be English law, not Delaware."]

## Related matters

- [slug — one line why related]

## Notes on confidentiality

[If heightened or clean-team, describe why. Who may see matter files. Whether cross-matter context is permissible even if globally on.]
```

## `history.md` seed

```markdown
# History: [Client] — [short description]

Append-only event log. Most recent at top.

---

## [YYYY-MM-DD] — Matter opened

Intake completed. Slug: `[slug]`. Status: active.
[Any initial context worth preserving beyond matter.md — e.g., "Opened in response to inbound MSA draft from [counterparty]."]
```

## Cross-matter context

The practice-level CLAUDE.md has a `Cross-matter context:` flag. When it's `off` (the default), a skill working in matter A **never reads** files in `matters/B/` for any other `B`. Period. This is the confidentiality guarantee the setting exists to provide.

When it's `on`, a skill may read files across matter folders only when the user explicitly asks it to (e.g., "compare our position on liability caps across the last five vendor matters"). Even when `on`, the default is to load only the active matter unless the user asks for a cross-matter view.

## What this skill does not do

- **Run a conflicts check.** Conflicts are the practitioner's/firm's job; the intake captures what the user declares.
- **Enforce retention.** Closing archives a matter; it does not delete. Retention policy is out of scope.
- **Auto-route outputs.** The substantive skill decides where to write; this skill tells it *which folder* is active, not what to put in it.
- **Decide whether cross-matter is appropriate.** It reads the flag and obeys.
